---
name: compliance-tracking
description: Track compliance requirements and audit readiness. Trigger with "compliance", "audit prep", "SOC 2", "ISO 27001", "GDPR", "regulatory requirement", or when the user needs help tracking, preparing for, or documenting compliance activities.
---

# Compliance Tracking

Help track compliance requirements, prepare for audits, and maintain regulatory readiness.

## Common Frameworks

| Framework | Focus | Key Requirements |
|-----------|-------|-----------------|
| SOC 2 | Service organizations | Security, availability, processing integrity, confidentiality, privacy |
| ISO 27001 | Information security | Risk assessment, security controls, continuous improvement |
| GDPR | Data privacy (EU) | Consent, data rights, breach notification, DPO |
| HIPAA | Healthcare data (US) | PHI protection, access controls, audit trails |
| PCI DSS | Payment card data | Encryption, access control, vulnerability management |

## Compliance Tracking Components

### Control Inventory
- Map controls to framework requirements
- Document control owners and evidence
- Track control effectiveness

### Audit Calendar
- Upcoming audit dates and deadlines
- Evidence collection timelines
- Remediation deadlines

### Evidence Management
- What evidence is needed for each control
- Where evidence is stored
- When evidence was last collected

### Gap Analysis
- Requirements vs. current state
- Prioritized remediation plan
- Timeline to compliance

## Output

Produce compliance status dashboards, gap analyses, audit prep checklists, and evidence collection plans.
