---
name: runbook
description: Create or update an operational runbook for a recurring task or procedure. Use when documenting a task that on-call or ops needs to run repeatably, turning tribal knowledge into exact step-by-step commands, adding troubleshooting and rollback steps to an existing procedure, or writing escalation paths for when things go wrong.
argument-hint: "<process or task name>"
---

# /runbook

> If you see unfamiliar placeholders or need to check which tools are connected, see [CONNECTORS.md](../../CONNECTORS.md).

Create a step-by-step operational runbook for a recurring task or procedure.

## Usage

```
/runbook $ARGUMENTS
```

## Output

```markdown
## Runbook: [Task Name]
**Owner:** [Team/Person] | **Frequency:** [Daily/Weekly/Monthly/As Needed]
**Last Updated:** [Date] | **Last Run:** [Date]

### Purpose
[What this runbook accomplishes and when to use it]

### Prerequisites
- [ ] [Access or permission needed]
- [ ] [Tool or system required]
- [ ] [Data or input needed]

### Procedure

#### Step 1: [Name]
```
[Exact command, action, or instruction]
```
**Expected result:** [What should happen]
**If it fails:** [What to do]

#### Step 2: [Name]
```
[Exact command, action, or instruction]
```
**Expected result:** [What should happen]
**If it fails:** [What to do]

### Verification
- [ ] [How to confirm the task completed successfully]
- [ ] [What to check]

### Troubleshooting
| Symptom | Likely Cause | Fix |
|---------|-------------|-----|
| [What you see] | [Why] | [What to do] |

### Rollback
[How to undo this if something goes wrong]

### Escalation
| Situation | Contact | Method |
|-----------|---------|--------|
| [When to escalate] | [Who] | [How to reach them] |

### History
| Date | Run By | Notes |
|------|--------|-------|
| [Date] | [Person] | [Any issues or observations] |
```

## If Connectors Available

If **~~knowledge base** is connected:
- Search for existing runbooks to update rather than create from scratch
- Publish the completed runbook to your ops wiki

If **~~ITSM** is connected:
- Link the runbook to related incident types and change requests
- Auto-populate escalation contacts from on-call schedules

## Tips

1. **Be painfully specific** — "Run the script" is not a step. "Run `python sync.py --prod --dry-run` from the ops server" is.
2. **Include failure modes** — What can go wrong at each step and what to do about it.
3. **Test the runbook** — Have someone unfamiliar with the process follow it. Fix where they get stuck.
