---
name: status-report
description: Generate a status report with KPIs, risks, and action items. Use when writing a weekly or monthly update for leadership, summarizing project health with green/yellow/red status, surfacing risks and decisions that need stakeholder attention, or turning a pile of project tracker activity into a readable narrative.
argument-hint: "[weekly | monthly | quarterly] [project or team]"
---

# /status-report

> If you see unfamiliar placeholders or need to check which tools are connected, see [CONNECTORS.md](../../CONNECTORS.md).

Generate a polished status report for leadership or stakeholders. See the **risk-assessment** skill for risk matrix frameworks and severity definitions.

## Usage

```
/status-report $ARGUMENTS
```

## Output

```markdown
## Status Report: [Project/Team] — [Period]
**Author:** [Name] | **Date:** [Date]

### Executive Summary
[3-4 sentence overview — what's on track, what needs attention, key wins]

### Overall Status: 🟢 On Track / 🟡 At Risk / 🔴 Off Track

### Key Metrics
| Metric | Target | Actual | Trend | Status |
|--------|--------|--------|-------|--------|
| [KPI] | [Target] | [Actual] | [up/down/flat] | 🟢/🟡/🔴 |

### Accomplishments This Period
- [Win 1]
- [Win 2]

### In Progress
| Item | Owner | Status | ETA | Notes |
|------|-------|--------|-----|-------|
| [Item] | [Person] | [Status] | [Date] | [Context] |

### Risks and Issues
| Risk/Issue | Impact | Mitigation | Owner |
|------------|--------|------------|-------|
| [Risk] | [Impact] | [What we're doing] | [Who] |

### Decisions Needed
| Decision | Context | Deadline | Recommended Action |
|----------|---------|----------|--------------------|
| [Decision] | [Why it matters] | [When] | [What I recommend] |

### Next Period Priorities
1. [Priority 1]
2. [Priority 2]
3. [Priority 3]
```

## If Connectors Available

If **~~project tracker** is connected:
- Pull project status, completed items, and upcoming milestones automatically
- Identify at-risk items and overdue tasks

If **~~chat** is connected:
- Scan recent team discussions for decisions and blockers to include
- Offer to post the finished report to a channel

If **~~calendar** is connected:
- Reference key meetings and decisions from the reporting period

## Tips

1. **Lead with the headline** — Busy leaders read the first 3 lines. Make them count.
2. **Be honest about risks** — Surfacing issues early builds trust. Surprises erode it.
3. **Make decisions easy** — For each decision needed, provide context and a recommendation.
